4 min read

Extending Claude Cowork with plugins

4 min read
19 min remaining

Out of the box, Claude Cowork can read your files, run code in a sandbox, browse the web, and connect to a growing list of apps through MCP connectors. Plugins go further: they bundle skills (opens in new tab), sub-agents (opens in new tab), and connectors (opens in new tab) into a single installable package built around a specific job.

A plugin is a pre-built toolkit for a role or workflow. Instead of wiring up connectors one at a time and re-explaining how your team works every session, you install a plugin and Claude knows the vocabulary, the steps, and the outputs your workflow expects.

What's inside a plugin

A plugin can include any combination of:

  • Skills (opens in new tab): step-by-step playbooks Claude loads automatically when a task matches. A "contract review" skill might tell Claude which clauses to flag, what your standard fallback positions are, and how to format the redline.
  • Subagents (opens in new tab): purpose-built assistants for specific kinds of work. Each runs in its own context window with a custom system prompt, specific tool access, and independent permissions.
  • Connectors (opens in new tab): the MCP integrations the plugin depends on (Salesforce, Asana, Slack, internal tools), bundled so you don't have to hunt for them.

When to reach for a plugin

Plugins earn their keep when your request depends on your org's specific context — your pipeline, your playbooks, your templates, your customers. Good signals:

  • You keep re-explaining the same workflow to Claude every session.
  • The task touches several tools in sequence (pull from CRM, draft in Docs, send via Slack).
  • There's a "right way" your team does this thing, and you want Claude to follow it consistently.

For one-off questions or general knowledge ("what's MEDDIC?", "draft a cold email"), skip the plugin and just ask.

Installing a plugin

Browse available plugins from the Claude Cowork plugin marketplace (opens in new tab), or wait for Claude to suggest one when it notices your request would benefit. Installation is a single click: approve the plugin and from there, you can use individual skills or chained skills in a workflow. You can disable or remove a plugin at any time from settings.

Building your own plugins

If your team has a workflow that doesn't exist as a plugin yet, you can build one. A plugin is a folder that can include skill files (Markdown with instructions), slash commands, subagents for specialized tasks that need their own context and tool permissions, and a manifest listing any MCP servers it depends on. Most teams start with a single skill for their most repetitive task and grow from there—adding a subagent when a job is big enough to warrant its own isolated context. Plugins can stay private to your org or be published to a marketplace for others to install.

A quick example

Say you run customer success and every renewal call follows the same prep ritual: pull the account from Salesforce, check recent Zendesk tickets, skim the last three Gong calls, and drop a briefing in a Google Doc.

Without a plugin, you explain that sequence to Claude every time. With a "Renewal prep" plugin installed, you type /prep-renewal Acme Corp and Claude runs the whole chain — connectors already wired up, format already defined, briefing landed in the right folder.