Chapter 03

Getting started

Chapter 03
24 min remaining

Getting Claude Cowork running is a one-time setup, but the first session is where you start to feel the difference. This section covers what you need installed, how to connect your files and apps, what Claude does (and asks before doing) once a task is underway, and a few starter prompts worth trying in your first ten minutes.

System requirements

  • Claude desktop app. Claude Cowork runs in the desktop app for macOS or Windows,
  • Paid Claude subscription. Claude Cowork is available on Pro, Max, Ultra, Team, and Enterprise plans.
  • Active internet connection throughout the session.

How to install

  1. Install the Claude desktop app (opens in new tab).
  2. Sign in. If you're on a Team or Enterprise plan, your admin may need to enable Claude Cowork for your org. See the Claude Cowork IT admin guide.
  3. Switch into Claude Cowork mode from the desktop app.

Setting up your first task

Here are three things to do the first time you open Claude Cowork:

  1. Connect your apps. Authenticate the MCP connectors you use most — Slack, Gmail, Drive, Asana, GitHub, and others. Claude Cowork will also suggest a connector whenever a task implies one.
  2. Review the permissions model. You can adjust your preferred permissions model for each chat or in your settings. Even when you are in “Act without asking” mode, Claude Cowork asks for confirmation before sensitive actions like downloads, deletions, and sharing changes. See more guidance here (opens in new tab).
  3. [Optional] Grant folder access. Claude Cowork sees no files until you explicitly connect a folder. You'll be prompted the first time you ask it to work with files, and you can connect more later.

What to expect during a task

When Claude is working on something in Claude Cowork, you can watch it work or step away. It walks through what it's doing at each step and surfaces its reasoning so you can follow along. If it's heading in the wrong direction, you can jump in mid-task and course-correct. For complex work, it may spin up multiple sub-agents running in parallel.

Two safeguards worth knowing about: Claude requires your permission to delete files and has strong guidance to require explicit confirmation when solving captchas, making purchases or engaging in financial transactions, handling sensitive data, deleting files, and modifying system files. Tasks can run for a while depending on complexity—monitor them if you want, or close the window and come back when Claude is done.

Global and folder instructions

You can give Claude standing instructions that apply to every Claude Cowork session. Use this for your preferred tone, output format, or background on your role and team.

To set global instructions

  1. Go to Settings > Claude Cowork in the Claude desktop app.
  2. Click "Edit" next to Global instructions.
  3. Type your instructions and save.

Folder instructions, which live in the Customize panel in Claude desktop, add project-specific context whenever you select a local folder. Claude can also update them on its own during a session as it learns more about how you work.

What to try in your first ten minutes

Pick one real task you were about to do yourself and hand it to Claude Cowork. Good starters:

  • Point it at a folder of PDFs and ask for a one-page brief.
  • Ask it to draft a status update from last week's messages in one Slack channel.
  • Give it a messy spreadsheet and ask it to clean the columns and produce a chart.

Don't start with a toy prompt. You'll learn more about Claude Cowork's strengths, weaknesses, and what kind of context it needs from one real task than from ten demos.