8 min read

Popular use cases

8 min read
15 min remaining

In this section, we share seven of the most common ways knowledge workers use Cowork, from research synthesis and meeting prep to inbox triage and catching up after time away. Each follows the same shape: the situation, what to ask Cowork, what you'll get back, and tips to get better results. The named roles are illustrative, but the patterns generalize across a wide range of work.

Turning a messy folder of research into a synthesized brief

A competitive intelligence analyst at a mid-market SaaS company has spent three weeks collecting articles, PDFs, screenshots, and notes about the competitive landscape. She needs a two-page brief for the product leadership meeting tomorrow.

What to ask Claude Cowork

I've connected the ~/Research/competitive-landscape folder. Read everything in it, then write a two-page brief for our product leads covering: (1) the three most important trends, (2) what each competitor is doing differently, (3) where we have the biggest gaps, and (4) two recommendations. Cite the source file for each claim. Save as competitive-brief.md in the same folder.

What you'll get back

A structured markdown brief in the folder you specified, with inline citations tying each point back to a source file. Claude Cowork will usually ask a clarifying question or two — about audience, length, or which sources to prioritize — before starting.

Tips

Tell Claude Cowork the reader and the decision the brief should support, not just the topic. Ask for citations from the start; retrofitting them is painful. If the folder is large, ask Claude Cowork to share its plan before diving in so you can correct course early.

Preparing for a meeting using scattered context

A partnerships lead has a quarterly review with a customer in 90 minutes. The relevant context is spread across a Gmail thread, two Slack DMs, a co-edited Google Doc, and her notes from the last meeting.

What to ask Claude Cowork

I have a meeting at 2pm with Sarah Chen from Acme about the Q3 partnership review. Pull together: (1) the most recent thread with her in Gmail, (2) our last two Slack exchanges, (3) the shared doc titled "Acme partnership Q3," and (4) my calendar notes from our previous meeting. Give me a one-page prep doc with the three things I should go in knowing and the two open questions to raise.

What you'll get back

A prep doc that threads together the relevant context from each source, with links back to the originals. Claude Cowork will tell you if any source was inaccessible — for example, if Gmail isn't connected yet.

Tips

Name the people, the topic, and the timebox. The more specific you are about what decision the meeting is about, the more useful the synthesis. Asking for the "top three" rather than a dump forces better prioritization.

Drafting a recurring report from source files

An engineering manager writes a weekly update every Friday. The content comes from the same places each time: an Asana board, a metrics CSV the data team publishes, and a blockers channel in Slack.

What to ask Claude Cowork

Draft this week's eng update in the format of ~/Reports/weekly-template.md. Pull shipped items from my Asana "Done this week" section, key metrics from the CSV at ~/Reports/metrics.csv, and blockers from the #eng-blockers Slack channel since Monday. Save as weekly-update-2026-04-10.md.

What you'll get back

A filled-in draft matching your template's structure, grounded in real files and real messages.

Tips

Build the template once and reuse it every week. Use scheduled tasks (opens in new tab) to have Claude Cowork start the draft automatically every Friday morning so it's waiting for you.

Inbox triage with context

A chief of staff returns from a long weekend to 120 unread emails. Some need immediate responses, some can wait, some can be archived, and a few need to be escalated.

What to ask Claude Cowork

Go through my unread Gmail from the last 72 hours. Categorize each thread as "needs a response today," "can wait a week," "FYI only," or "escalate to [exec]." For each "needs a response today," draft a two-sentence reply in a separate file I can review before sending. Don't send anything — just draft.

What you'll get back

A triage summary plus a file of draft replies. Claude Cowork will never send email on your behalf without explicit confirmation on each send.

Tips

Give Claude Cowork a quick rundown of the people and projects that matter before it starts triaging. A line like "anything from the board or referencing a sales pipeline dashboard should escalate to me first" helps it sort signal from noise far more accurately than category rules alone. Without that context, Claude has to guess at importance from sender domains and subject lines, which works for obvious cases but misses the nuance.

Building a project plan from a kickoff doc

A marketing ops lead just finished a website-redesign kickoff. The notes are messy, the scope is half-defined, and she needs a plan by tomorrow morning.

What to ask Claude Cowork

Read ~/Projects/website-redesign/kickoff-notes.md. Turn it into a project plan with milestones, task breakdown under each milestone, owners (use the names mentioned in the notes), a rough timeline assuming a six-week delivery, and a risks section. Output as both a markdown doc and a CSV.

What you'll get back

Two files: a readable plan for humans and a structured CSV for your tracker. Claude Cowork will flag anywhere the kickoff notes were ambiguous rather than inventing details.

Tips

Ask for the ambiguity list explicitly ("flag anything you had to guess"). Resolving five clarifying questions up front is faster than catching invented details later.

Comparing options across documents

A finance analyst has five vendor proposals for a new analytics tool. She needs a head-to-head comparison and a short recommendation for her director.

What to ask Claude Cowork

In ~/Vendors/proposals there are five PDFs from different analytics vendors. Extract from each: price, implementation timeline, what's included, what's extra, SLAs, and references. Produce a comparison table as an .xlsx file and a short written recommendation explaining which two I should shortlist and why.

What you'll get back

A spreadsheet with one row per option and one column per criterion, plus a written rationale. Claude Cowork will note where a proposal was silent on a criterion rather than guessing.

Tips

Define your criteria up front. If you don't, Claude Cowork will pick reasonable ones—but they may not be your reasonable ones.

Popular use cases - Claude Cowork Product Guide | Claude by Anthropic