2 min read

Product overview

2 min read
26 min remaining

Claude Cowork is the place where work gets done. It meets your work where it already lives: local files and folders, connected cloud apps like Slack and Google Drive, and the browser via Claude in Chrome. Claude can also work across Excel, PowerPoint, and Word, carrying context from one to the other so an analysis and the deck that presents it happen in a single session.

Key capabilities

  • Local file access. Read from and write to files on your machine directly. No uploading, no downloading, no copying things into a chat window.
  • Sub-agents (opens in new tab). Break large tasks into pieces and run them in parallel to streamline work.
  • Real deliverables. Produce Excel files with working formulas, PowerPoint decks, and formatted documents you can hand off without reformatting. Spreadsheets and slides can be opened and refined further in Claude for Excel (opens in new tab) and Claude for PowerPoint (opens in new tab).
  • Long-running work. Work on a task for as long as it takes. Keep the app open and come back to finished work.
  • Scheduled tasks. (opens in new tab) Save a task once and run it on demand, or set it to run on a cadence—every Monday morning, every quarter close, every Friday at five.
  • Projects (opens in new tab). Group related tasks into their own workspace with files, context, instructions, and memory that persist across sessions.

Claude product matrix: when to use what

Claude product matrix: when to use what
SurfaceBest forPrimary usersWhere it runsExample task
ChatConversational drafting, research, and analysis in a chat interfaceAnyoneBrowser, desktop, mobile"Summarize this report and draft a response."
Claude CodeAgentic coding inside a repo — building, refactoring, testingDevelopersTerminal, IDE"Refactor this module and run the tests."
Claude CoworkCross-app knowledge work that touches files and multiple toolsKnowledge workers (analysts, PMs, operators, researchers, marketers, lawyers)Claude desktop app"Read the five vendor PDFs in my Downloads folder, compare them on price and SLAs, and put the result in a spreadsheet."
Product overview - Claude Cowork Product Guide | Claude by Anthropic